Skip to main content
API Docs
Release Notes
How to Get Support
English
Français
Deutsch
Bahasa Indonesia
Italiano
日本語
한국어
Português
Pусский
简体中文
Español
繁體中文
English
API Docs
Release Notes
How to Get Support
English
Français
Deutsch
Bahasa Indonesia
Italiano
日本語
한국어
Português
Pусский
简体中文
Español
繁體中文
English
Search for articles...
All Collections
Claude for Education
Claude for Education
4 articles
Get started with Claude for Education at your university (for Owners/Admins)
Use Claude for Education at your university
Set up the Claude LTI in Canvas by Instructure
Who owns and manages the data of my Claude for Education account?