Skip to main content
API Docs
Release Notes
How to Get Support
English
Français
Deutsch
Bahasa Indonesia
Italiano
日本語
한국어
Português
Pусский
简体中文
Español
繁體中文
English
API Docs
Release Notes
How to Get Support
English
Français
Deutsch
Bahasa Indonesia
Italiano
日本語
한국어
Português
Pусский
简体中文
Español
繁體中文
English
Search for articles...
All Collections
Claude Desktop
Claude Desktop
8 articles
General
Install Claude Desktop
Deploy Claude Desktop for Windows
Deploy Claude Desktop for macOS
Enterprise configuration
Use quick entry with Claude Desktop on Mac
Desktop extensions
Enabling and using the desktop extension allowlist
Deploying enterprise-grade MCP servers with desktop extensions
Getting Started with Local MCP Servers on Claude Desktop