All CollectionsIdentity management (SSO, JIT, SCIM)Identity management (SSO, JIT, SCIM)Configure single sign-on, provisioning, and directory sync for your team.15 articlesArticlesImportant considerations before enabling single sign-on (SSO) and JIT/SCIM provisioningSet up single sign-on (SSO)Set up JIT or SCIM provisioningSwitch to a different Identity Provider (IdP)How SCIM sync works for Enterprise organizationsCollectionsSetup by identity provider5 articlesTroubleshooting by identity provider5 articles