All CollectionsClaude in ChromeClaude in ChromeBring Claude into your browser to work alongside any page.5 articlesGet started with Claude in ChromeClaude in Chrome permissions guideUse Claude in Chrome safelyClaude in Chrome admin controlsClaude in Chrome troubleshooting