All CollectionsClaude CoworkClaude CoworkCollaborate with Claude on shared workspaces and long-running tasks.13 articlesGet started with Claude CoworkUse Claude Cowork safelyUse Claude Cowork on web, desktop, and mobileUse Claude Cowork on Team and Enterprise plansUse the built-in browser in Claude CoworkSet up browser use in Claude Cowork for Team and Enterprise plansUse live artifacts in Claude CoworkSchedule recurring tasks in Claude CoworkWhat happened to Dispatch in Claude CoworkOrganize your tasks with projects in Claude CoworkLet Claude use your computer in CoworkMonitor Claude Cowork activity with OpenTelemetryClaude Cowork and chat are one Claude