Privacy and legal
23 articles
Where can I learn more about Anthropic's Privacy practices?
Business Associate Agreements (BAA) for Commercial Customers
What Certifications has Anthropic obtained?
What is Anthropic’s policy for handling governmental requests for user information?
Why am I receiving an 'Output blocked by content filtering policy' error?
I think a user is infringing my copyright or other intellectual property. How do I report it?
How do I view and sign your Data Processing Addendum (DPA)?
Why am I receiving an 'Output blocked by content filtering policy' error?
Updates to our Acceptable Use Policy (now “Usage Policy”), Consumer Terms of Service, and Privacy Policy
Consumer Terms of Service Updates
Terms of Service Updates
Official Anthropic marketing email addresses
Reporting, Blocking, and Removing Content from Claude
Does Anthropic crawl data from the web, and how can site owners block the crawler?
Online Safety Contacts
Claude 4 Invite Sweepstakes Official Rules
Designated point of contact for users in the EU
Can I use my Outputs to train an AI model?
Report a Concern: Australian DIS Standard compliance
Unauthorized Anthropic stock sales and investment scams
Covered Models
Covered Models under a Business Associate Agreement (BAA)
Using Claude for Legal Work: Privilege, Confidentiality, and How to Think About Configuration
