All CollectionsSafeguardsSafeguardsHow Claude is built to be helpful, harmless, and honest.19 articlesOur Approach to User SafetyExceptions to our Usage PolicySafeguards warnings and appealsAPI Safeguards ToolsLaw Enforcement RequestsResponsible Use of Anthropic's Models: Guidelines for Organizations Serving MinorsReport, block, and remove content from ClaudeCSAM Detection and ReportingPublic vulnerability reportingUsing Agents According to Our Usage PolicyCreating a new account after deletionModel Safety Bug Bounty ProgramCrisis Helpline Support in ClaudeIdentity verification on ClaudeCyber Verification ProgramAge assurance on ClaudeChild safety guidance for developersCyber Verification Program Security RequirementsAnthropic Cyber Defender Program Requirements