All CollectionsTeam and Enterprise plansTeam and Enterprise plansSet up your workspace, add seats, and administer Claude across your organization.96 articlesCollectionsPlan overviews3 articlesGet started8 articlesBilling7 articlesAdmin management38 articlesAnalytics and usage6 articlesCapabilities12 articlesSecurity and compliance22 articles